# Claude Customer Support Agent

An advanced, fully customizable customer support chat interface powered by Claude and leveraging Amazon Bedrock Knowledge Bases for knowledge retrieval.
![preview](tutorial/preview.png)

## Key Features

-  AI-powered chat using Anthropic's Claude model
-  Amazon Bedrock integration for contextual knowledge retrieval
-  Real-time thinking & debug information display
-  Knowledge base source visualization
-  User mood detection & appropriate agent redirection
-  Highly customizable UI with shadcn/ui components

##  Getting Started

1. Clone this repository
2. Install dependencies: `npm install` (requires Node.js 20 or later; the app uses the Anthropic TypeScript SDK, `@anthropic-ai/sdk` v1.x)
3. Set up your environment variables (see Configuration section)
4. Run the development server: `npm run dev`
5. Open [http://localhost:3000](http://localhost:3000) in your browser

## ⚙️ Configuration

Create a `.env.local` file in the root directory with the following variables:

```
ANTHROPIC_API_KEY=your_anthropic_api_key
BAWS_ACCESS_KEY_ID=your_aws_access_key
BAWS_SECRET_ACCESS_KEY=your_aws_secret_key
```

Note: We are adding a 'B' in front of the AWS environment variables for a reason that will be discussed later in the deployment section.

##  How to Get Your Keys

### Claude API Key

1. Visit [console.anthropic.com](https://console.anthropic.com/dashboard)
2. Sign up or log in to your account
3. Click on "Get API keys"
4. Copy the key and paste it into your `.env.local` file

### AWS Access Key and Secret Key

Follow these steps to obtain your AWS credentials:

1. Log in to the AWS Management Console
2. Navigate to the IAM (Identity and Access Management) dashboard

3. In the left sidebar, click on "Users"

4. Click "Create user" and follow the prompts to create a new user
   ![Add User](tutorial/create-user.png)
5. On the Set Permission page, select the "Attach policies directly" policy
   ![Attach Policy](tutorial/attach.png)
5. On the permissions page, use the "AmazonBedrockFullAccess" policy
   ![Attach Policy](tutorial/bedrock.png)
6. Review and create the user
7. On the Summary page, click on Create access key.
8. Then select "Application running on an AWS compute service". Add a description if desired, then click "Create".
9. You will now see the Access Key ID and Secret Access Key displayed. Note that these keys are only visible once during creation, so be sure to save them securely.
   ![Access Keys](tutorial/access-keys.png)
8. Copy these keys and paste them into your `.env.local` file

Note: Make sure to keep your keys secure and never share them publicly.


##  Amazon Bedrock RAG Integration

This project utilizes Amazon Bedrock for Retrieval-Augmented Generation (RAG). To set up:

1. Ensure you have an AWS account with Bedrock access.
2. Create a Bedrock knowledge base in your desired AWS region.
3. Index your documents/sources in the knowledge base. For more info on that, check the "How to Create Your Own Knowledge Base" section.
4. In `ChatArea.tsx`, update the `knowledgeBases` array with your knowledge base IDs and names:

```typescript
const knowledgeBases: KnowledgeBase[] = [
  { id: "your-knowledge-base-id", name: "Your KB Name" },
  // Add more knowledge bases as needed
];
```

The application will use these knowledge bases for context retrieval during conversations.

### How to Create Your Own Knowledge Base

To create your own knowledge base:

1. Go to your AWS Console and select Amazon Bedrock.
2. In the left side menu, click on "Knowledge base" under "More".

3. Click on "Create knowledge base".
   ![Create Knowledge Base](tutorial/create-knowledge-base.png)
4. Give your knowledge base a name. You can leave "Create a new service role".
5. Choose a source for your knowledge base. In this example, we'll use Amazon S3 storage service.
   ![Choose Source](tutorial/choose-source.png)

   Note: If you're using the S3 storage service, you'll need to create a bucket first where you will upload your files. Alternatively, you can also upload your files after the creation of a knowledge base.

6. Click "Next".
7. Choose a location for your knowledge base. This can be S3 buckets, folders, or even single documents.
8. Click "Next".
9. Select your preferred embedding model. In this case, we'll use Titan Text Embeddings 2.
10. Select "Quick create a new vector store".
11. Confirm and create your knowledge base.
12. Once you have done this, get your knowledge base ID from the knowledge base overview.


##  Switching Models

This project supports multiple Claude models. To switch between models:

1. In `ChatArea.tsx`, the `models` array defines available models:

```typescript
const models: Model[] = [
  { id: "claude-haiku-4-5-20251001", name: "Claude Haiku 4.5" },
  { id: "claude-sonnet-4-6", name: "Claude Sonnet 4.6" },
  // Add more models as needed
];
```

2. The `selectedModel` state variable controls the currently selected model:

```typescript
const [selectedModel, setSelectedModel] = useState("claude-haiku-4-5-20251001");
```

3. To implement model switching in the UI, a dropdown component is used that updates the `selectedModel`.


##  Customization

This project leverages shadcn/ui components, offering a high degree of customization:

* Modify the UI components in the `components/ui` directory
* Adjust the theme in `app/globals.css`
* Customize the layout and functionality in individual component files
* Modify the theme colors and styles by editing the `styles/themes.js` file:

```javascript
// styles/themes.js
export const themes = {
  neutral: {
    light: {
      // Light mode colors for neutral theme
    },
    dark: {
      // Dark mode colors for neutral theme
    }
  },
  // Add more themes here
};
```
You can add new themes or modify existing ones by adjusting the color values in this file.

##  Deploy with AWS Amplify

To deploy this application using AWS Amplify, follow these steps:

1. Go to your AWS Console and select Amplify.
2. Click on "Create new app" (image link to be added later).
3. Select GitHub (or your preferred provider) as the source.
4. Choose this repository.
5. Edit the YAML file to contain:

   ```yaml
   version: 1
   frontend:
     phases:
       preBuild:
         commands:
           - npm ci --cache .npm --prefer-offline
       build:
         commands:
           - npm run build # Next.js build runs first
           - echo "ANTHROPIC_API_KEY=$ANTHROPIC_API_KEY" >> .env
           - echo "KNOWLEDGE_BASE_ID=$KNOWLEDGE_BASE_ID" >> .env
           - echo "BAWS_ACCESS_KEY_ID=$BAWS_ACCESS_KEY_ID" >> .env
           - echo "BAWS_SECRET_ACCESS_KEY=$BAWS_SECRET_ACCESS_KEY" >> .env
     artifacts:
       baseDirectory: .next
       files:
         - "**/*"
     cache:
       paths:
         - .next/cache/**/*
         - .npm/**/*
   ```

6. Choose to create a new service role or use an existing one. Refer to the "Service Role" section for more information.
7. Click on "Advanced settings" and add your environmental variables:

   ```
   ANTHROPIC_API_KEY=your_anthropic_api_key
   BAWS_ACCESS_KEY_ID=your_aws_access_key
   BAWS_SECRET_ACCESS_KEY=your_aws_secret_key
   ```
   The reason we are adding a 'B' in front of the keys here is because AWS doesn't allow keys in Amplify to start with "AWS".

8. Click "Save and deploy" to start the deployment process.

Your application will now be deployed using AWS Amplify.


### Service Role

Once your application is deployed, if you selected to create a new service role:

1. Go to your deployments page
2. Select the deployment you just created
3. Click on "App settings"
4. Copy the Service role ARN
5. Go to the IAM console and find this role
6. Attach the "AmazonBedrockFullAccess" policy to the role

This ensures that your Amplify app has the necessary permissions to interact with Amazon Bedrock.

##  Customized Deployment and Development
This project now supports flexible deployment and development configurations, allowing you to include or exclude specific components (left sidebar, right sidebar) based on your needs.
Configuration
The inclusion of sidebars is controlled by a config.ts file, which uses environment variables to set the configuration:
```typescript
typescriptCopytype Config = {
  includeLeftSidebar: boolean;
  includeRightSidebar: boolean;
};

const config: Config = {
  includeLeftSidebar: process.env.NEXT_PUBLIC_INCLUDE_LEFT_SIDEBAR === "true",
  includeRightSidebar: process.env.NEXT_PUBLIC_INCLUDE_RIGHT_SIDEBAR === "true",
};

export default config;
```

This configuration uses two environment variables:

NEXT_PUBLIC_INCLUDE_LEFT_SIDEBAR: Set to "true" to include the left sidebar
NEXT_PUBLIC_INCLUDE_RIGHT_SIDEBAR: Set to "true" to include the right sidebar

## NPM Scripts
The package.json includes several new scripts for different configurations:

```bash
npm run dev: Runs the full app with both sidebars (default)
npm run build: Builds the full app with both sidebars (default)
npm run dev:full: Same as npm run dev
npm run dev:left: Runs the app with only the left sidebar
npm run dev:right: Runs the app with only the right sidebar
npm run dev:chat: Runs the app with just the chat area (no sidebars)
npm run build:full: Same as npm run build
npm run build:left: Builds the app with only the left sidebar
npm run build:right: Builds the app with only the right sidebar
npm run build:chat: Builds the app with just the chat area (no sidebars)
```

Usage
To use a specific configuration:

For development: Run the desired script (e.g., npm run dev:left)
For production: Build with the desired script (e.g., npm run build:right)

These scripts set the appropriate environment variables before running or building the application, allowing you to easily switch between different configurations.
This flexibility allows you to tailor the application's layout to your specific needs, whether for testing, development, or production deployment.

## Appendix

This project is a prototype and is provided on an "as-is" basis. It is not intended for production use and may contain bugs, errors, or inconsistencies. By using this prototype, you acknowledge and agree that:
- The software is provided in a pre-release, beta, or trial form.
- It may not be suitable for production or mission-critical environments.
- The developers are not responsible for any issues, data loss, or damages resulting from its use.
- No warranties or guarantees of any kind are provided, either expressed or implied.
- Support for this prototype may be limited or unavailable.
- Use of this prototype is at your own risk. We encourage you to report any issues or provide feedback to help improve future versions.
